# DOCX Library Tutorial

Generate .docx files with JavaScript/TypeScript.

**Important: Read this entire document before starting.** Critical formatting rules and common pitfalls are covered throughout - skipping sections may result in corrupted files or rendering issues.

## Setup
Assumes docx is already installed globally
If not installed: `npm install -g docx`

```javascript
const { Document, Packer, Paragraph, TextRun, Table, TableRow, TableCell, ImageRun, Media, 
        Header, Footer, AlignmentType, PageOrientation, LevelFormat, ExternalHyperlink, 
        InternalHyperlink, TableOfContents, HeadingLevel, BorderStyle, WidthType, TabStopType, 
        TabStopPosition, UnderlineType, ShadingType, VerticalAlign, SymbolRun, PageNumber,
        FootnoteReferenceRun, Footnote, PageBreak } = require('docx');

// Create & Save
const doc = new Document({ sections: [{ children: [/* content */] }] });
Packer.toBuffer(doc).then(buffer => fs.writeFileSync("doc.docx", buffer)); // Node.js
Packer.toBlob(doc).then(blob => { /* download logic */ }); // Browser
```

## Text & Formatting
```javascript
// IMPORTANT: Never use \n for line breaks - always use separate Paragraph elements
// ❌ WRONG: new TextRun("Line 1\nLine 2")
// ✅ CORRECT: new Paragraph({ children: [new TextRun("Line 1")] }), new Paragraph({ children: [new TextRun("Line 2")] })

// Basic text with all formatting options
new Paragraph({
  alignment: AlignmentType.CENTER,
  spacing: { before: 200, after: 200 },
  indent: { left: 720, right: 720 },
  children: [
    new TextRun({ text: "Bold", bold: true }),
    new TextRun({ text: "Italic", italics: true }),
    new TextRun({ text: "Underlined", underline: { type: UnderlineType.DOUBLE, color: "FF0000" } }),
    new TextRun({ text: "Colored", color: "FF0000", size: 28, font: "Arial" }), // Arial default
    new TextRun({ text: "Highlighted", highlight: "yellow" }),
    new TextRun({ text: "Strikethrough", strike: true }),
    new TextRun({ text: "x2", superScript: true }),
    new TextRun({ text: "H2O", subScript: true }),
    new TextRun({ text: "SMALL CAPS", smallCaps: true }),
    new SymbolRun({ char: "2022", font: "Symbol" }), // Bullet •
    new SymbolRun({ char: "00A9", font: "Arial" })   // Copyright © - Arial for symbols
  ]
})
```

## Styles & Professional Formatting

```javascript
const doc = new Document({
  styles: {
    default: { document: { run: { font: "Arial", size: 24 } } }, // 12pt default
    paragraphStyles: [
      // Document title style - override built-in Title style
      { id: "Title", name: "Title", basedOn: "Normal",
        run: { size: 56, bold: true, color: "000000", font: "Arial" },
        paragraph: { spacing: { before: 240, after: 120 }, alignment: AlignmentType.CENTER } },
      // IMPORTANT: Override built-in heading styles by using their exact IDs
      { id: "Heading1", name: "Heading 1", basedOn: "Normal", next: "Normal", quickFormat: true,
        run: { size: 32, bold: true, color: "000000", font: "Arial" }, // 16pt
        paragraph: { spacing: { before: 240, after: 240 }, outlineLevel: 0 } }, // Required for TOC
      { id: "Heading2", name: "Heading 2", basedOn: "Normal", next: "Normal", quickFormat: true,
        run: { size: 28, bold: true, color: "000000", font: "Arial" }, // 14pt
        paragraph: { spacing: { before: 180, after: 180 }, outlineLevel: 1 } },
      // Custom styles use your own IDs
      { id: "myStyle", name: "My Style", basedOn: "Normal",
        run: { size: 28, bold: true, color: "000000" },
        paragraph: { spacing: { after: 120 }, alignment: AlignmentType.CENTER } }
    ],
    characterStyles: [{ id: "myCharStyle", name: "My Char Style",
      run: { color: "FF0000", bold: true, underline: { type: UnderlineType.SINGLE } } }]
  },
  sections: [{
    properties: { page: { margin: { top: 1440, right: 1440, bottom: 1440, left: 1440 } } },
    children: [
      new Paragraph({ heading: HeadingLevel.TITLE, children: [new TextRun("Document Title")] }), // Uses overridden Title style
      new Paragraph({ heading: HeadingLevel.HEADING_1, children: [new TextRun("Heading 1")] }), // Uses overridden Heading1 style
      new Paragraph({ style: "myStyle", children: [new TextRun("Custom paragraph style")] }),
      new Paragraph({ children: [
        new TextRun("Normal with "),
        new TextRun({ text: "custom char style", style: "myCharStyle" })
      ]})
    ]
  }]
});
```

**Professional Font Combinations:**
- **Arial (Headers) + Arial (Body)** - Most universally supported, clean and professional
- **Times New Roman (Headers) + Arial (Body)** - Classic serif headers with modern sans-serif body
- **Georgia (Headers) + Verdana (Body)** - Optimized for screen reading, elegant contrast

**Key Styling Principles:**
- **Override built-in styles**: Use exact IDs like "Heading1", "Heading2", "Heading3" to override Word's built-in heading styles
- **HeadingLevel constants**: `HeadingLevel.HEADING_1` uses "Heading1" style, `HeadingLevel.HEADING_2` uses "Heading2" style, etc.
- **Include outlineLevel**: Set `outlineLevel: 0` for H1, `outlineLevel: 1` for H2, etc. to ensure TOC works correctly
- **Use custom styles** instead of inline formatting for consistency
- **Set a default font** using `styles.default.document.run.font` - Arial is universally supported
- **Establish visual hierarchy** with different font sizes (titles > headers > body)
- **Add proper spacing** with `before` and `after` paragraph spacing
- **Use colors sparingly**: Default to black (000000) and shades of gray for titles and headings (heading 1, heading 2, etc.)
- **Set consistent margins** (1440 = 1 inch is standard)


## Lists (ALWAYS USE PROPER LISTS - NEVER USE UNICODE BULLETS)
```javascript
// Bullets - ALWAYS use the numbering config, NOT unicode symbols
// CRITICAL: Use LevelFormat.BULLET constant, NOT the string "bullet"
const doc = new Document({
  numbering: {
    config: [
      { reference: "bullet-list",
        levels: [{ level: 0, format: LevelFormat.BULLET, text: "•", alignment: AlignmentType.LEFT,
          style: { paragraph: { indent: { left: 720, hanging: 360 } } } }] },
      { reference: "first-numbered-list",
        levels: [{ level: 0, format: LevelFormat.DECIMAL, text: "%1.", alignment: AlignmentType.LEFT,
          style: { paragraph: { indent: { left: 720, hanging: 360 } } } }] },
      { reference: "second-numbered-list", // Different reference = restarts at 1
        levels: [{ level: 0, format: LevelFormat.DECIMAL, text: "%1.", alignment: AlignmentType.LEFT,
          style: { paragraph: { indent: { left: 720, hanging: 360 } } } }] }
    ]
  },
  sections: [{
    children: [
      // Bullet list items
      new Paragraph({ numbering: { reference: "bullet-list", level: 0 },
        children: [new TextRun("First bullet point")] }),
      new Paragraph({ numbering: { reference: "bullet-list", level: 0 },
        children: [new TextRun("Second bullet point")] }),
      // Numbered list items
      new Paragraph({ numbering: { reference: "first-numbered-list", level: 0 },
        children: [new TextRun("First numbered item")] }),
      new Paragraph({ numbering: { reference: "first-numbered-list", level: 0 },
        children: [new TextRun("Second numbered item")] }),
      // ⚠️ CRITICAL: Different reference = INDEPENDENT list that restarts at 1
      // Same reference = CONTINUES previous numbering
      new Paragraph({ numbering: { reference: "second-numbered-list", level: 0 },
        children: [new TextRun("Starts at 1 again (because different reference)")] })
    ]
  }]
});

// ⚠️ CRITICAL NUMBERING RULE: Each reference creates an INDEPENDENT numbered list
// - Same reference = continues numbering (1, 2, 3... then 4, 5, 6...)
// - Different reference = restarts at 1 (1, 2, 3... then 1, 2, 3...)
// Use unique reference names for each separate numbered section!

// ⚠️ CRITICAL: NEVER use unicode bullets - they create fake lists that don't work properly
// new TextRun("• Item")           // WRONG
// new SymbolRun({ char: "2022" }) // WRONG
// ✅ ALWAYS use numbering config with LevelFormat.BULLET for real Word lists
```

## Tables
```javascript
// Complete table with margins, borders, headers, and bullet points
const tableBorder = { style: BorderStyle.SINGLE, size: 1, color: "CCCCCC" };
const cellBorders = { top: tableBorder, bottom: tableBorder, left: tableBorder, right: tableBorder };

new Table({
  columnWidths: [4680, 4680], // ⚠️ CRITICAL: Set column widths at table level - values in DXA (twentieths of a point)
  margins: { top: 100, bottom: 100, left: 180, right: 180 }, // Set once for all cells
  rows: [
    new TableRow({
      tableHeader: true,
      children: [
        new TableCell({
          borders: cellBorders,
          width: { size: 4680, type: WidthType.DXA }, // ALSO set width on each cell
          // ⚠️ CRITICAL: Always use ShadingType.CLEAR to prevent black backgrounds in Word.
          shading: { fill: "D5E8F0", type: ShadingType.CLEAR }, 
          verticalAlign: VerticalAlign.CENTER,
          children: [new Paragraph({ 
            alignment: AlignmentType.CENTER,
            children: [new TextRun({ text: "Header", bold: true, size: 22 })]
          })]
        }),
        new TableCell({
          borders: cellBorders,
          width: { size: 4680, type: WidthType.DXA }, // ALSO set width on each cell
          shading: { fill: "D5E8F0", type: ShadingType.CLEAR },
          children: [new Paragraph({ 
            alignment: AlignmentType.CENTER,
            children: [new TextRun({ text: "Bullet Points", bold: true, size: 22 })]
          })]
        })
      ]
    }),
    new TableRow({
      children: [
        new TableCell({
          borders: cellBorders,
          width: { size: 4680, type: WidthType.DXA }, // ALSO set width on each cell
          children: [new Paragraph({ children: [new TextRun("Regular data")] })]
        }),
        new TableCell({
          borders: cellBorders,
          width: { size: 4680, type: WidthType.DXA }, // ALSO set width on each cell
          children: [
            new Paragraph({ 
              numbering: { reference: "bullet-list", level: 0 },
              children: [new TextRun("First bullet point")] 
            }),
            new Paragraph({ 
              numbering: { reference: "bullet-list", level: 0 },
              children: [new TextRun("Second bullet point")] 
            })
          ]
        })
      ]
    })
  ]
})
```

**IMPORTANT: Table Width & Borders**
- Use BOTH `columnWidths: [width1, width2, ...]` array AND `width: { size: X, type: WidthType.DXA }` on each cell
- Values in DXA (twentieths of a point): 1440 = 1 inch, Letter usable width = 9360 DXA (with 1" margins)
- Apply borders to individual `TableCell` elements, NOT the `Table` itself

**Precomputed Column Widths (Letter size with 1" margins = 9360 DXA total):**
- **2 columns:** `columnWidths: [4680, 4680]` (equal width)
- **3 columns:** `columnWidths: [3120, 3120, 3120]` (equal width)

## Links & Navigation
```javascript
// TOC (requires headings) - CRITICAL: Use HeadingLevel only, NOT custom styles
// ❌ WRONG: new Paragraph({ heading: HeadingLevel.HEADING_1, style: "customHeader", children: [new TextRun("Title")] })
// ✅ CORRECT: new Paragraph({ heading: HeadingLevel.HEADING_1, children: [new TextRun("Title")] })
new TableOfContents("Table of Contents", { hyperlink: true, headingStyleRange: "1-3" }),

// External link
new Paragraph({
  children: [new ExternalHyperlink({
    children: [new TextRun({ text: "Google", style: "Hyperlink" })],
    link: "https://www.google.com"
  })]
}),

// Internal link & bookmark
new Paragraph({
  children: [new InternalHyperlink({
    children: [new TextRun({ text: "Go to Section", style: "Hyperlink" })],
    anchor: "section1"
  })]
}),
new Paragraph({
  children: [new TextRun("Section Content")],
  bookmark: { id: "section1", name: "section1" }
}),
```

## Images & Media
```javascript
// Basic image with sizing & positioning
// CRITICAL: Always specify 'type' parameter - it's REQUIRED for ImageRun
new Paragraph({
  alignment: AlignmentType.CENTER,
  children: [new ImageRun({
    type: "png", // NEW REQUIREMENT: Must specify image type (png, jpg, jpeg, gif, bmp, svg)
    data: fs.readFileSync("image.png"),
    transformation: { width: 200, height: 150, rotation: 0 }, // rotation in degrees
    altText: { title: "Logo", description: "Company logo", name: "Name" } // IMPORTANT: All three fields are required
  })]
})
```

## Page Breaks
```javascript
// Manual page break
new Paragraph({ children: [new PageBreak()] }),

// Page break before paragraph
new Paragraph({
  pageBreakBefore: true,
  children: [new TextRun("This starts on a new page")]
})

// ⚠️ CRITICAL: NEVER use PageBreak standalone - it will create invalid XML that Word cannot open
// ❌ WRONG: new PageBreak() 
// ✅ CORRECT: new Paragraph({ children: [new PageBreak()] })
```

## Headers/Footers & Page Setup
```javascript
const doc = new Document({
  sections: [{
    properties: {
      page: {
        margin: { top: 1440, right: 1440, bottom: 1440, left: 1440 }, // 1440 = 1 inch
        size: { orientation: PageOrientation.LANDSCAPE },
        pageNumbers: { start: 1, formatType: "decimal" } // "upperRoman", "lowerRoman", "upperLetter", "lowerLetter"
      }
    },
    headers: {
      default: new Header({ children: [new Paragraph({ 
        alignment: AlignmentType.RIGHT,
        children: [new TextRun("Header Text")]
      })] })
    },
    footers: {
      default: new Footer({ children: [new Paragraph({ 
        alignment: AlignmentType.CENTER,
        children: [new TextRun("Page "), new TextRun({ children: [PageNumber.CURRENT] }), new TextRun(" of "), new TextRun({ children: [PageNumber.TOTAL_PAGES] })]
      })] })
    },
    children: [/* content */]
  }]
});
```

## Tabs
```javascript
new Paragraph({
  tabStops: [
    { type: TabStopType.LEFT, position: TabStopPosition.MAX / 4 },
    { type: TabStopType.CENTER, position: TabStopPosition.MAX / 2 },
    { type: TabStopType.RIGHT, position: TabStopPosition.MAX * 3 / 4 }
  ],
  children: [new TextRun("Left\tCenter\tRight")]
})
```

## Constants & Quick Reference
- **Underlines:** `SINGLE`, `DOUBLE`, `WAVY`, `DASH`
- **Borders:** `SINGLE`, `DOUBLE`, `DASHED`, `DOTTED`  
- **Numbering:** `DECIMAL` (1,2,3), `UPPER_ROMAN` (I,II,III), `LOWER_LETTER` (a,b,c)
- **Tabs:** `LEFT`, `CENTER`, `RIGHT`, `DECIMAL`
- **Symbols:** `"2022"` (•), `"00A9"` (©), `"00AE"` (®), `"2122"` (™), `"00B0"` (°), `"F070"` (✓), `"F0FC"` (✗)

## Critical Issues & Common Mistakes
- **CRITICAL: PageBreak must ALWAYS be inside a Paragraph** - standalone PageBreak creates invalid XML that Word cannot open
- **ALWAYS use ShadingType.CLEAR for table cell shading** - Never use ShadingType.SOLID (causes black background).
- Measurements in DXA (1440 = 1 inch) | Each table cell needs ≥1 Paragraph | TOC requires HeadingLevel styles only
- **ALWAYS use custom styles** with Arial font for professional appearance and proper visual hierarchy
- **ALWAYS set a default font** using `styles.default.document.run.font` - Arial recommended
- **ALWAYS use columnWidths array for tables** + individual cell widths for compatibility
- **NEVER use unicode symbols for bullets** - always use proper numbering configuration with `LevelFormat.BULLET` constant (NOT the string "bullet")
- **NEVER use \n for line breaks anywhere** - always use separate Paragraph elements for each line
- **ALWAYS use TextRun objects within Paragraph children** - never use text property directly on Paragraph
- **CRITICAL for images**: ImageRun REQUIRES `type` parameter - always specify "png", "jpg", "jpeg", "gif", "bmp", or "svg"
- **CRITICAL for bullets**: Must use `LevelFormat.BULLET` constant, not string "bullet", and include `text: "•"` for the bullet character
- **CRITICAL for numbering**: Each numbering reference creates an INDEPENDENT list. Same reference = continues numbering (1,2,3 then 4,5,6). Different reference = restarts at 1 (1,2,3 then 1,2,3). Use unique reference names for each separate numbered section!
- **CRITICAL for TOC**: When using TableOfContents, headings must use HeadingLevel ONLY - do NOT add custom styles to heading paragraphs or TOC will break
- **Tables**: Set `columnWidths` array + individual cell widths, apply borders to cells not table
- **Set table margins at TABLE level** for consistent cell padding (avoids repetition per cell)